# Sentry triage × Claude Managed Agents

Scheduled deployment: cron → Managed Agents session → Sentry MCP search and
optional Seer RCA → `/mnt/session/outputs/TRIAGE_REPORT.md`. Sentry auth is a
refreshable `mcp_oauth` vault credential; the sandbox never holds a token.

## When the user asks to set this up, get it working, or debug it

1. **Invoke `/claude-api` first.** That skill loads the full Managed Agents API reference (agents, sessions, environments, events, webhooks, deployments, vaults, memory stores). Use it as the source of truth for any SDK call or resource file you edit. Don't guess field names.
2. **Read `./skill.md`** and walk the user through its checklist in order. It has the gotchas (vault always sends `Authorization: Bearer`, `allow_mcp_servers` vs `allowed_hosts`, archive-to-reauthorize, deployment pins an agent version, DST cron semantics, auto-pause) and the debugging table.
3. **Use the installed Sentry plugin** to list the organizations and projects the user can access, and ask them to pick the target. Never guess. If the plugin's `sentry` MCP server is not authenticated, ask the user to run `/mcp` and sign in.
4. **Explain the two OAuth grants** before the second browser window opens: Claude Code's plugin credential serves this conversation; the grant `oauth_setup.py` saves to the vault serves unattended runs. Never inspect or copy Claude Code's credential storage, and never put a Sentry token in `.env`, a shell variable, or the agent prompt.
5. **Run the flow**: `uv sync`, then `./agents/setup.sh --org <slug> --project <slug>` (stop while the user approves in the browser; on Sentry's screen only **Inspect Issues & Events** and **Seer** stay checked), then `uv run python deploy.py`, then `uv run python run_now.py`. Read the `credential: validation status` line from setup and any `session.error` from the run, and inspect the downloaded report.
6. **Recognize the SSO limitation.** If validation says `invalid`, or the first run fails with `mcp_authentication_failed_error` or 403s inside tool results, the organization is rejecting the user-bound MCP OAuth token (SSO enforcement or a similar policy; not specific to any one org). The org-issued token that would work needs `Authorization: Sentry-Bearer`, and the vault can only send `Bearer`. Do not loop on re-authorizing. Show the user the README's "Known limitations" and the `sentry-cli` alternative it points to.
7. **Do not leave the schedule active without asking.** `uv run python teardown.py` removes everything for a disposable evaluation.

Provisioning is `./agents/setup.sh` (ant 2.0 or later, `jq`, `uv`): it records the slugs in ignored `sentry-config.json`, runs `ant apply --yes agents environments vaults`, which creates the agent, environment, and vault and records their IDs in `claude-lock.json`, then runs `oauth_setup.py` when the vault has no credential for `https://mcp.sentry.dev/mcp`. Re-runs publish file edits as a new agent version and re-pin the deployment through `deploy.py`. If `ant apply` prints `refusing to apply`, show the user the reason before reaching for `--force`.

The agent uses `mcp_servers` + a fail-closed `mcp_toolset` with four tools enabled (`search_issues`, `search_events`, `get_sentry_resource`, `analyze_issue_with_seer`). A new resource is one more file (`memory_stores/<name>.yaml`, another `vaults/<name>.yaml`) added to the `ant apply` line in `setup.sh`; its ID lands in `claude-lock.json`, read it with `lockfile_id()` the way `deploy.py` does.
