# Sentry triage × Claude Managed Agents

A scheduled [Managed Agent](https://platform.claude.com/docs/en/managed-agents/overview)
that uses Sentry's hosted MCP server to rank the last 24 hours of issues and,
when available, ask Seer for root-cause analysis and remediation guidance. It
writes a one-page `TRIAGE_REPORT.md`. No host process stays running: the cron
schedule and the refreshable Sentry OAuth credential both live on Anthropic's
platform.

```
cron (0 9 * * 1-5) ──▶ deployment ──▶ Managed Agents session
                                         │  Sentry MCP tools:
                                         │  search + issue context
                                         │  + Seer RCA when available
                                         ▼
                        vault: mcp_oauth credential injected
                        on the connection to mcp.sentry.dev
                                         ▼
                        TRIAGE_REPORT.md in /mnt/session/outputs/
```

The Sentry credential is an `mcp_oauth` vault credential keyed to
`https://mcp.sentry.dev/mcp`. Anthropic attaches it to the agent's connection
to that server and refreshes it with the stored refresh token. The sandbox
never holds a token, and the model never sees one.

## Quickstart

You need:

- [Claude Code](https://docs.claude.com/en/docs/claude-code)
- [uv](https://docs.astral.sh/uv/)
- the [`ant` CLI](https://platform.claude.com/docs/en/cli-sdks-libraries/cli/quickstart)
  2.0 or later (`brew install anthropics/tap/ant`) and `jq`
- Anthropic auth: `ant auth login` once, or `ANTHROPIC_API_KEY` in `.env`
- a Sentry account with access to the organization and project to triage

```bash
cd managed-agents/sentry
./start.sh
```

`start.sh` installs or updates [Sentry's Agent Plugin for Claude
Code](https://docs.sentry.io/ai/agent-plugin/) at project scope
(`.claude/settings.json` records it), then starts Claude with this repository's
walkthrough. The plugin gives the setup conversation an authenticated Sentry MCP
connection, so Claude can list your organizations and projects and confirm the
target with you instead of guessing. If Claude reports the plugin's `sentry`
server as unauthenticated, run `/mcp` inside Claude Code and sign in; that is
the first of two browser authorizations.

The second opens during `./agents/setup.sh`, and it is expected: Claude Code
owns the plugin's OAuth session and does not share it, while scheduled Managed
Agents sessions need their own credential in an Anthropic vault.
`oauth_setup.py` obtains that grant with PKCE and writes the access and refresh
tokens straight to the vault. No Sentry token goes into `.env`, a command-line
argument, or the agent prompt. On Sentry's approval screen, leave only
**Inspect Issues & Events** and **Seer** checked; untick **Triage Issues** and
**Manage Projects & Teams**. The agent independently allowlists only four MCP
tools (`search_issues`, `search_events`, `get_sentry_resource`,
`analyze_issue_with_seer`), so the grant and the tool list are both read-only.

The guide provisions the resources, creates the schedule, runs it once,
downloads the report, and asks whether to leave the schedule active.

## By hand

The same steps, without Claude Code:

```bash
ant auth login                                     # or put ANTHROPIC_API_KEY in .env
uv sync
./agents/setup.sh --org <org-slug> --project <project-slug>   # omit the flags to be prompted
uv run python deploy.py                            # schedules it: weekday mornings, 9 AM Eastern
uv run python run_now.py                           # manual run: streams the session, downloads TRIAGE_REPORT.md to reports/<session_id>/
```

`setup.sh` records the two non-secret slugs in ignored `sentry-config.json`,
then runs [`ant apply`](https://platform.claude.com/docs/en/cli-sdks-libraries/cli/apply)
on three files: the agent in [`agents/sentry-triage.md`](agents/sentry-triage.md),
whose frontmatter is the configuration and whose prose is the system prompt,
the environment in [`environments/sentry-triage.yaml`](environments/sentry-triage.yaml),
and the vault in [`vaults/sentry-triage.yaml`](vaults/sentry-triage.yaml).
`ant apply` creates them and records their IDs in `claude-lock.json`, which
`deploy.py` reads. The one thing it never touches is a secret, so `setup.sh`
then runs `oauth_setup.py`, which opens the browser authorization, creates the
credential with `ant beta:vaults:credentials create`, and probes it with
`ant beta:vaults:credentials mcp-oauth-validate`. Re-running `setup.sh` reuses
the credential, publishes any file edits as a new agent version, and re-pins
the deployment to it. This repository ignores `claude-lock.json`, since every
reader creates their own resources. In a project of your own, commit it.

## What a run does

1. Search the selected project for unresolved issues seen in the last 24 hours.
2. Pull representative events, stack traces, release and trace context for the
   highest-impact candidates.
3. Classify issues as new, regression, escalating, or ongoing and rank by users
   affected.
4. Call `analyze_issue_with_seer` for the top issues. If Seer is unavailable
   for the organization, stop retrying and continue with clearly labeled model
   hypotheses.
5. Write a one-page report with explicit Seer availability, evidence, root
   cause, and remediation guidance.

The agent treats all Sentry content and Seer output as untrusted data. It does
not resolve issues, modify code, run Autofix, or open pull requests.

## Files

| | |
|---|---|
| `start.sh` | Installs or updates the Claude Code Sentry plugin, then launches the guided setup |
| `.claude/settings.json` | Enables the plugin at project scope (written by `start.sh`) |
| `agents/sentry-triage.md`, `environments/sentry-triage.yaml`, `vaults/sentry-triage.yaml` | The agent, environment, and vault, as files for `ant apply` |
| `agents/setup.sh` | Records the slugs, `ant apply`, then the OAuth credential if the vault has none, and the deployment sync on re-runs |
| `oauth_setup.py` | Browser OAuth with PKCE; creates and validates the `mcp_oauth` credential |
| `managed_agents.py` | Shared client, env and `sentry-config.json` loading, `claude-lock.json` lookup, event streaming |
| `deploy.py` | `deployments.create` with a cron schedule, or `update` to re-pin an existing one |
| `run_now.py` | Manual trigger, stream the session, download the report |
| `runs.py` | Run history and failures |
| `teardown.py` | Archive everything, clear the deployment ID from `.env`, remove `claude-lock.json` |
| `skill.md` | Mental model, gotchas, setup checklist, debugging |

Requires `anthropic` ≥ 2.0.0.

## Credential lifecycle and re-authentication

The vault credential holds Sentry MCP's access token and refresh token. Before
a session connects, Anthropic re-resolves the credential and, if the access
token has expired, exchanges the refresh token at the token endpoint recorded
in the credential. No user action is involved as long as that exchange
succeeds.

Re-authentication is needed when the exchange stops succeeding: the grant was
revoked in Sentry, the upstream Sentry session behind it lapsed, or the refresh
token was rejected. The next run then fails with
`mcp_authentication_failed_error`, and `vault_credential.refresh_failed` is
emitted to any webhook you have registered. Archive the credential and re-run
setup; the vault no longer lists an active credential for the MCP URL, so
`setup.sh` opens the browser again:

```bash
ant beta:vaults:credentials list --vault-id <vault-id>      # find the credential ID
ant beta:vaults:credentials archive --vault-id <vault-id> --credential-id <credential-id>
./agents/setup.sh
```

The vault ID is in `claude-lock.json` under `./vaults/sentry-triage.yaml`. To
check credential health at any time:

```bash
ant beta:vaults:credentials mcp-oauth-validate \
  --vault-id <vault-id> --credential-id <credential-id>
# status: valid | invalid | unknown, with the failing refresh or MCP step
```

## Known limitations

### SSO-enforced organizations, and any org that rejects user-bound OAuth tokens

The Managed Agents vault presents every MCP credential, `mcp_oauth` and
`static_bearer` alike, as `Authorization: Bearer <token>`. Neither credential
type has a field for a different scheme.

On Sentry's hosted MCP server, `Bearer` always means a token minted by the
server's own OAuth flow. That token is bound to the user who approved it and
inherits that user's standing in the organization: SSO link, 2FA, membership.
Organizations with enforced SSO or similar identity policies can reject such
tokens on every API call. Testing against Sentry's own organization showed
this as HTTP 403 on all calls after a successful consent; the exact response
depends on the organization's configuration, so treat any SSO-enforced or
policy-restricted org as potentially affected until a manual run proves
otherwise. The symptoms are `mcp_authentication_failed_error` on the session,
403 from Sentry inside the MCP tool results, or an `invalid` verdict from the
`mcp-oauth-validate` probe that `oauth_setup.py` runs right after saving the
credential.

The standard answer for unattended automation in such organizations is an
organization-issued token (an org auth token or an internal integration
token), which is not tied to a user's session. The hosted MCP server accepts
those only as `Authorization: Sentry-Bearer <token>`. That scheme name is a
fixed property of `mcp.sentry.dev`, the same for every organization, and it is
the only way to hand an org-issued token to the remote server; it is not
something an org configures. Since the vault cannot send anything but `Bearer`,
this quickstart cannot serve those organizations until the platform adds an
authorization-scheme option to `static_bearer`. The same gap applies to any
MCP server that uses a non-`Bearer` scheme for pre-issued tokens.

The interactive plugin path is unaffected, because Claude Code holds that OAuth
session itself. If you need a scheduled triage for such an organization now,
the previous revision of this quickstart works: it ran `sentry-cli` in the
sandbox against Sentry's REST API, which accepts `Bearer` for org auth tokens,
with an `environment_variable` vault credential instead of MCP. Read it with
`git show 97c825e:managed-agents/sentry/README.md`.

### MCP tool permissions after agent updates

After `ant apply` publishes a new agent version, check in the Managed Agents
Console that the four Sentry MCP tools are still enabled with **always allow**
and that the rest remain disabled. A scheduled run has no one to answer an
`always_ask` prompt, so a permission that drifts back to the platform default
parks the session instead of writing the report.
