# Setup tips & tricks: scheduled Sentry triage with an MCP OAuth vault credential

Things that aren't obvious from the docs and tend to cost debugging time. Use
the checklist at the bottom when walking someone through the quickstart.

---

## Mental model

### Two Sentry authorizations, on purpose

```
./start.sh
  ├─ installs/updates the Sentry plugin for Claude Code (.claude/settings.json)
  └─ launches this guided setup
       │
       ├─ plugin MCP (Claude Code's own OAuth; /mcp to sign in):
       │    list orgs and projects, confirm the target with the user
       │
       └─ ./agents/setup.sh --org <slug> --project <slug>
            ├─ sentry-config.json: the two non-secret slugs
            ├─ ant apply: agent + environment + vault → claude-lock.json
            └─ oauth_setup.py: browser grant → mcp_oauth credential in the vault
                               → mcp-oauth-validate probe

cron → deployment → session ──(vault injects token)──▶ mcp.sentry.dev
                                                        issues + optional Seer RCA
                                                        └── TRIAGE_REPORT.md
```

Claude Code owns the plugin's credential and does not expose it; the vault owns
the scheduled agent's credential and Anthropic refreshes it. Never inspect or
copy Claude Code's credential files, and never put a Sentry token in `.env`,
the shell environment, or the agent prompt.

### Where the token lives

An `mcp_oauth` credential is keyed by `mcp_server_url`. When a session's agent
declares an `mcp_servers` entry with exactly that URL, Anthropic attaches the
token to the connection outside the sandbox. The container never holds it, so
there is nothing for a prompt injection to read. Two things must match
character for character: the agent's `mcp_servers[].url` and the credential's
`auth.mcp_server_url`, both `https://mcp.sentry.dev/mcp`.

What this doesn't give you: the agent can do anything the grant and the
enabled tools allow. Both are read-only here. The grant is what the user
approved on Sentry's consent screen (**Inspect Issues & Events** and **Seer**
only) and the `mcp_toolset` is fail-closed with four tools enabled, so tools
Sentry adds later do not appear.

### A deployment is the whole host process

A **deployment** bundles the agent, environment, vault, and initial user
message with a cron schedule. Sessions start themselves on Anthropic infra.
Nothing runs on your machine after `deploy.py`.

---

## Gotchas

### The vault always sends `Authorization: Bearer`

Both MCP credential types (`mcp_oauth`, `static_bearer`) present the token as
`Authorization: Bearer <token>`; there is no field for another scheme. On
Sentry's hosted MCP server, `Bearer` means a token from its own OAuth flow,
which is bound to the approving user and inherits that user's standing in the
org. SSO-enforced or otherwise policy-restricted organizations can reject that
token on every call (seen as 403s on Sentry's own org; assume any SSO org may
behave this way until a manual run proves otherwise). The fix those orgs
expect, an org auth token or internal integration token, reaches the server
only as `Authorization: Sentry-Bearer <token>`, a fixed scheme of
`mcp.sentry.dev` that no org can change and the vault cannot send. The consent
completes and the credential saves either way, so `oauth_setup.py` runs
`mcp-oauth-validate` right after create to catch it when the probe can. There
is no in-vault workaround; the README's "Known limitations" has the details and
the `sentry-cli` alternative.

### `allow_mcp_servers` is separate from `allowed_hosts`

Under `networking.type: limited`, the sandbox's `allowed_hosts` gates what
shell commands can reach, and `allow_mcp_servers: true` is the separate opt-in
for the platform's own connection to declared MCP servers. This environment
keeps `allowed_hosts: []`, so `bash` has no network and Sentry is reachable
only through the MCP tools. Drop `allow_mcp_servers` and the session fails with
`mcp_egress_blocked_error`.

### The credential is created once, and archiving is how you re-authorize

`setup.sh` lists the vault's credentials and skips OAuth if one already
matches the MCP URL. Archived credentials are not listed, so the re-auth path
is: archive, re-run `setup.sh`, approve in the browser. The vault ID is in
`claude-lock.json` under `./vaults/sentry-triage.yaml`:

```bash
ant beta:vaults:credentials list --vault-id <vault-id>
ant beta:vaults:credentials archive --vault-id <vault-id> --credential-id <credential-id>
./agents/setup.sh
```

`mcp_server_url`, `token_endpoint`, and `client_id` are immutable on a
credential, which is why replacement rather than update is the path.

### The deployment pins an agent version

An agent update writes a new agent version, and sessions you start by hand use
the latest. The deployment doesn't: it keeps the version it pinned at create
time, so a prompt edit alone never reaches scheduled runs. Re-running
`./agents/setup.sh` does both halves: `ant apply` publishes the change, then
`deploy.py` (which setup runs when `.env` has a deployment ID) calls
`deployments.update` to re-pin to the latest. The bare agent ID means "latest
version". The same call sends the environment ID, `vault_ids`, and the first
message, because the deployment also keeps the ones it was created with. That
matters after you recreate a vault or environment, or change the org or project
in `sentry-config.json`.

### Cron is wall-clock, with DST edges

`0 9 * * 1-5` in `America/New_York` fires at 9:00 AM Eastern regardless of
DST. Times that don't exist on spring-forward day are skipped, and times that
occur twice on fall-back day fire twice. If that matters, schedule outside 1-3
AM local or use UTC. Runs may start up to 10 seconds late, granularity is
per-minute, and an org can have up to 1,000 deployments.

After `deployments.create`, check `schedule.upcoming_runs_at` in the response
to confirm the expression fires when you expect (`deploy.py` prints it).

### Permanent failures auto-pause the deployment

`vault_not_found_error`, `agent_archived_error`, and
`environment_archived_error` pause the deployment and set `paused_reason`, so a
misconfigured deployment doesn't keep failing on schedule indefinitely.
Transient failures (rate limits, backend errors) don't pause. `runs.py` lists
both: every trigger writes a deployment run record with `error.type` when no
session was produced.

### `pause` is not `archive`

`pause` stops future scheduled triggers. In-flight sessions keep running, and
manual runs still work while paused. `unpause` resumes from the next occurrence
(missed runs are not backfilled). `archive` is terminal.

### Report files lag the session by a few seconds

The agent writes to `/mnt/session/outputs/`, which the Files API captures
automatically. Indexing can lag 1-3 seconds after the session goes idle, so
`run_now.py` retries the empty list a few times before giving up.

### Seer unavailable is not an auth failure

Seer may be unavailable because the organization has not enabled it, the plan
does not include it, repository/code mappings are absent, or the issue category
is not supported. The agent tries once per run, then labels the rest **Model
hypothesis** instead of retrying. A Seer result is evidence-backed advice, not
permission to run Autofix or open a pull request.

---

## Setup checklist

1. Confirm `uv`, `ant` 2.0+, `jq`, and Claude Code are installed. Sign in
   once with [`ant auth login`](https://platform.claude.com/docs/en/cli-sdks-libraries/cli/quickstart)
   or put only `ANTHROPIC_API_KEY` in `.env`. The `ant` CLI and the SDK share
   the login.
2. Use the Sentry plugin's MCP tools to list the organizations and projects the
   user can access. If the plugin's `sentry` server is not authenticated, ask
   the user to run `/mcp` and sign in. Ask them to choose the target; do not
   infer a production project.
3. `uv sync`.
4. `./agents/setup.sh --org <organization-slug> --project <project-slug>` →
   writes `sentry-config.json`, `ant apply` creates the agent, environment, and
   vault and writes `claude-lock.json`, then `oauth_setup.py` opens the
   browser. Explain the second consent before it opens and stop while the user
   completes it. Read back the `credential: validation status` line; `invalid`
   means the SSO/custom-scheme limitation above.
5. `uv run python deploy.py` → reads the three IDs from `claude-lock.json`,
   creates the deployment, appends `CLAUDE_DEPLOYMENT_ID` to `.env`. Check the
   printed upcoming runs.
6. `uv run python run_now.py` → streams a manual run and downloads
   `TRIAGE_REPORT.md` to `reports/<session_id>/`. Watch for `session.error`,
   especially `mcp_authentication_failed_error`.
7. Verify the report: searches are constrained to the selected org and project,
   top issues are ranked by users affected, Seer status is explicit, each top
   issue labels either **Seer RCA** or **Model hypothesis**, and no issue state,
   code, or pull request was changed.
8. Ask before leaving the cron deployment active. `uv run python runs.py` shows
   history.

To change the prompt or model later, edit `agents/sentry-triage.md` and re-run
`./agents/setup.sh`. It publishes the change and re-pins the deployment (see
the gotcha above).

To stop: `uv run python teardown.py` archives the deployment and everything in
`claude-lock.json` (the vault's credential goes with it), then removes the
deployment ID from `.env` and deletes the lockfile. Skip it to leave the
schedule running. Afterwards `./agents/setup.sh` and `deploy.py` start from
scratch. If teardown fails partway, fix the cause and run it again.

## Debugging a failed run

| Symptom | Likely cause |
|---|---|
| `mcp_authentication_failed_error` on the first run, or `mcp-oauth-validate` says `invalid` right after setup | The organization rejects the user-bound MCP OAuth token (SSO enforcement or a similar policy). The org-issued token it would accept needs `Sentry-Bearer`, which the vault cannot send. See the README's "Known limitations" |
| `mcp_authentication_failed_error` after runs that used to work | Refresh failed: grant revoked or upstream session lapsed. `mcp-oauth-validate` shows the failing step. Archive the credential and re-run `./agents/setup.sh` |
| `mcp_egress_blocked_error` | `allow_mcp_servers: true` missing from the environment's `networking`. Restore it and re-run setup |
| Session runs but never calls a Sentry tool | `mcp_toolset` missing or its `mcp_server_name` does not match the `mcp_servers` entry, or the tools were disabled in the Console after an agent update |
| Session parks waiting for a confirmation | A tool's `permission_policy` is `always_ask`. Scheduled runs have no one to answer; set it back to `always_allow` and re-pin |
| 403 from Sentry inside a tool result | The grant lacks the skill (approve **Inspect Issues & Events** and **Seer**), or the organization rejects user-bound OAuth tokens (see the first row) |
| `runs.py` shows `vault_not_found_error` or `vault_archived_error` | Vault deleted or archived while the deployment still references it. `ant apply` notices too and refuses to guess: run `ant apply --force --yes vaults` to create a replacement, then `./agents/setup.sh`, which adds the credential to the new vault and points the deployment's `vault_ids` at it. The failure paused the deployment, so finish with `ant beta:deployments unpause --deployment-id $CLAUDE_DEPLOYMENT_ID` |
| `ant apply` prints `refusing to apply` | A resource in `claude-lock.json` was changed, archived, or deleted in the Console. The plan says which and why. `--force` overwrites the edit or creates a replacement |
| Scheduled time passed, no run record | Deployment paused (check `paused_reason`), or you're checking before the up-to-10s jitter |
| `run_now.py` finds no files | Report indexing lag. The script retries, but if it still comes up empty, check the streamed transcript for whether the agent wrote the file |

---

## Production notes

- Keep the grant read-only. A prompt injection in an issue title can at worst
  read what the on-call engineer could; with **Triage Issues** approved it
  could resolve or reassign issues.
- The report lands in the session's files, not your inbox. For delivery,
  register a `session.status_idled` webhook, download the report, and post it
  to Slack (the [`../slack`](../slack) quickstart has the webhook pattern).
  Subscribe to `vault_credential.refresh_failed` on the same webhook to hear
  about a lapsed grant before the next morning's run fails.
